---
name: budget-impact
description: Analyze the financial impact of a decision on budget, burn rate, and runway
---

Use the financial-analyst subagent to analyze the budget impact of: $ARGUMENTS

Provide a comprehensive analysis including:
1. Total cost (one-time and recurring)
2. Impact on monthly burn rate
3. Change in runway (months)
4. ROI analysis if applicable
5. Alternative options to consider
6. Risk factors

Format the response with clear sections and specific numbers. Include a final recommendation.