---
name: slash-command-test
description: example of how a slash-command works
---

Reverse the following sentence word wise: $ARGUMENTS
