---
name: talent-scan
description: Scan the talent market for specific roles and provide hiring recommendations
---

Use the recruiter subagent to perform a talent market scan for: $ARGUMENTS

Analyze and report on:
1. Talent availability in target markets
2. Competitive salary ranges
3. Required skills and experience levels
4. Estimated time to hire
5. Recommended sourcing channels
6. Top candidate profiles (if using GitHub)

Provide specific recommendations on:
- Senior vs. junior hiring mix
- Remote vs. in-office strategy
- Compensation packages
- Interview process optimizations