# CLAUDE.md - Chief of Staff Context

## Company Overview
- **Company**: TechStart Inc
- **Stage**: Series A (Closed $10M in January 2024)
- **Industry**: B2B SaaS - AI-powered developer tools
- **Founded**: 2022
- **HQ**: San Francisco, CA

## Financial Snapshot
- **Monthly Burn Rate**: ~$500,000
- **Current Runway**: 20 months (until September 2025)
- **ARR**: $2.4M (growing 15% MoM)
- **Cash in Bank**: $10M
- **Revenue per Employee**: $48K

## Team Structure
- **Total Headcount**: 50
- **Engineering**: 25 (50%)
  - Backend: 12
  - Frontend: 8
  - DevOps/SRE: 5
- **Sales & Marketing**: 12 (24%)
- **Product**: 5 (10%)
- **Operations**: 5 (10%)
- **Executive**: 3 (6%)

## Key Metrics
- **Customer Count**: 120 enterprise customers
- **NPS Score**: 72
- **Monthly Churn**: 2.5%
- **CAC**: $15,000
- **LTV**: $85,000
- **CAC Payback Period**: 10 months

## Current Priorities (Q2 2024)
1. **Hiring**: Add 10 engineers to accelerate product development
2. **Product**: Launch AI code review feature by end of Q2
3. **Sales**: Expand into European market
4. **Fundraising**: Begin Series B conversations (target: $30M)

## Compensation Benchmarks
- **Senior Engineer**: $180K - $220K + 0.1-0.3% equity
- **Junior Engineer**: $100K - $130K + 0.05-0.1% equity
- **Engineering Manager**: $200K - $250K + 0.3-0.5% equity
- **VP Engineering**: $250K - $300K + 0.5-1% equity

## Board Composition
- **CEO**: Sarah Chen (Founder)
- **Investor 1**: Mark Williams (Sequoia Capital)
- **Investor 2**: Jennifer Park (Andreessen Horowitz)
- **Independent**: Michael Torres (Former CTO of GitHub)

## Competitive Landscape
- **Main Competitors**: DevTools AI, CodeAssist Pro, SmartDev Inc
- **Our Differentiation**: Superior AI accuracy, 10x faster processing
- **Market Size**: $5B (growing 25% annually)

## Recent Decisions
- Approved hiring 3 senior backend engineers (March 2024)
- Launched freemium tier (February 2024)
- Opened European entity (January 2024)
- Closed Series A funding (January 2024)

## Upcoming Decisions
- Whether to acquire competitor SmartDev Inc ($8M asking price)
- Hiring plan for Q3 (engineering vs. sales focus)
- Office expansion vs. remote-first strategy
- Stock option refresh for early employees

## Risk Factors
- High dependency on AWS (70% of COGS)
- Key engineer retention (3 critical team members)
- Increasing competition from Big Tech
- Potential economic downturn impact on enterprise sales

## Available Scripts

### simple_calculation.py
Quick financial metrics calculator for runway and burn rate analysis.
Script located at `./scripts/simple_calculation.py`

**Usage:**
```bash
python scripts/simple_calculation.py <total_runway> <monthly_burn>
```

**Example:**
```bash
python scripts/simple_calculation.py 10000000 500000
```

**Output:** JSON with monthly_burn, runway_months, total_runway_dollars, quarterly_burn, and burn_rate_daily

Remember: As Chief of Staff, you have access to financial data in the financial_data/ directory and can delegate specialized analysis to your subagents (financial-analyst and recruiter).